# Individual Contributor License Agreement ("Agreement") v2.2

Thank you for your interest in the Anthropic SDK for Rust project (the "Project"), owned and managed by Anthropic, PBC (the "Company"). To clarify the intellectual property license granted with Contributions from any person or entity, the Company must have on file a signed Contributor License Agreement ("CLA") from each Contributor, indicating agreement with the license terms below. This agreement is for your protection as a Contributor as well as the protection of the Company and its users. It does not change your rights to use your own Contributions for any other purpose.

You accept and agree to the following terms and conditions for Your Contributions (present and future) that you submit to the Company. In return, the Company shall not use Your Contributions in a way that is contrary to the public benefit or inconsistent with its bylaws in effect at the time of the Contribution. Except for the license granted herein to the Company and recipients of software distributed by the Company, You reserve all right, title, and interest in and to Your Contributions.

## 1. Definitions

"You" (or "Your") shall mean the copyright owner or legal entity authorized by the copyright owner that is making this Agreement with the Company. For legal entities, the entity making a Contribution and all other entities that control, are controlled by, or are under common control with that entity are considered to be a single Contributor. For the purposes of this definition, "control" means (i) the power, direct or indirect, to cause the direction or management of such entity, whether by contract or otherwise, or (ii) ownership of fifty percent (50%) or more of the outstanding shares, or (iii) beneficial ownership of such entity.

"Contribution" shall mean any original work of authorship, including any modifications or additions to an existing work, that is intentionally submitted by You to the Company for inclusion in, or documentation of, any of the products owned or managed by the Company (the "Work"). For the purposes of this definition, "submitted" means any form of electronic, verbal, or written communication sent to the Company or its representatives, including but not limited to communication on electronic mailing lists, source code control systems, and issue tracking systems that are managed by, or on behalf of, the Company for the purpose of discussing and improving the Work, but excluding communication that is conspicuously marked or otherwise designated in writing by You as "Not a Contribution."

## 2. Grant of Copyright License

Subject to the terms and conditions of this Agreement, You hereby grant to the Company and to recipients of software distributed by the Company a perpetual, worldwide, non-exclusive, no-charge, royalty-free, irrevocable copyright license to reproduce, prepare derivative works of, publicly display, publicly perform, sublicense, and distribute Your Contributions and such derivative works.

## 3. Grant of Patent License

Subject to the terms and conditions of this Agreement, You hereby grant to the Company and to recipients of software distributed by the Company a perpetual, worldwide, non-exclusive, no-charge, royalty-free, irrevocable (except as stated in this section) patent license to make, have made, use, offer to sell, sell, import, and otherwise transfer the Work, where such license applies only to those patent claims licensable by You that are necessarily infringed by Your Contribution(s) alone or by combination of Your Contribution(s) with the Work to which such Contribution(s) was submitted. If any entity institutes patent litigation against You or any other entity (including a cross-claim or counterclaim in a lawsuit) alleging that your Contribution, or the Work to which you have contributed, constitutes direct or contributory patent infringement, then any patent licenses granted to that entity under this Agreement for that Contribution or Work shall terminate as of the date such litigation is filed.

## 4. Legal Entitlement

You represent that you are legally entitled to grant the above license. If your employer(s) has rights to intellectual property that you create that includes your Contributions, you represent that you have received permission to make Contributions on behalf of that employer, that your employer has waived such rights for your Contributions to the Company, or that your employer has executed a separate Corporate CLA with the Company.

## 5. Original Creation

You represent that each of Your Contributions is Your original creation (see section 7 for submissions on behalf of others). You represent that Your Contribution submissions include complete details of any third-party license or other restriction (including, but not limited to, related patents and trademarks) of which you are personally aware and which are associated with any part of Your Contributions.

## 6. Support and Warranties

You are not expected to provide support for Your Contributions, except to the extent You desire to provide support. You may provide support for free, for a fee, or not at all. Unless required by applicable law or agreed to in writing, You provide Your Contributions on an "AS IS" BASIS, WITHOUT WARRANTIES OR CONDITIONS OF ANY KIND, either express or implied, including, without limitation, any warranties or conditions of TITLE, NON-INFRINGEMENT, MERCHANTABILITY, or FITNESS FOR A PARTICULAR PURPOSE.

## 7. Third-Party Work

Should You wish to submit work that is not Your original creation, You may submit it to the Company separately from any Contribution, identifying the complete details of its source and of any license or other restriction (including, but not limited to, related patents, trademarks, and license agreements) of which you are personally aware, and conspicuously marking the work as "Submitted on behalf of a third-party: [named here]".

## 8. Notification

You agree to notify the Company of any facts or circumstances of which you become aware that would make these representations inaccurate in any respect.
