# Code of Conduct

## Our commitment

We are committed to providing a welcoming and respectful environment
for everyone who participates in this project, regardless of age,
body size, disability, ethnicity, gender identity and expression,
level of experience, nationality, personal appearance, race,
religion, or sexual identity and orientation.

## Expected behavior

- Use welcoming and inclusive language.
- Respect differing viewpoints and experiences.
- Accept constructive criticism gracefully.
- Focus on what is best for the community and the project.
- Show empathy toward other community members.

## Unacceptable behavior

- Harassment, intimidation, or discrimination in any form.
- Trolling, insulting or derogatory comments, and personal or
  political attacks.
- Public or private harassment.
- Publishing others' private information without explicit permission.
- Other conduct that could reasonably be considered inappropriate in
  a professional setting.

## Scope

This Code of Conduct applies to all project spaces, including
issues, pull requests, discussions, and any other communication
channels associated with this project. It also applies when an
individual is representing the project in public spaces.

## Reporting

If you experience or witness unacceptable behavior, contact
opensource@anthropic.com. All reports will be reviewed
promptly and confidentially.

## Enforcement

Participants who violate this Code of Conduct may be warned,
temporarily banned, or permanently removed from project
participation, as determined by the project maintainers. Maintainers
who do not follow or enforce this Code of Conduct may face the same
consequences.

## Attribution

This Code of Conduct is adapted from the Contributor Covenant,
version 2.1.
