# Anthropic SDK for Rust

[![crates.io](https://img.shields.io/crates/v/anthropic.svg)](https://crates.io/crates/anthropic)
[![docs.rs](https://img.shields.io/docsrs/anthropic.svg)](https://docs.rs/anthropic)

> [!IMPORTANT]
> As of version 0.1.0, the `anthropic` crate is developed and maintained by Anthropic, with a different API from 0.0.x. Versions 0.0.9 and below were a community-built SDK by Abdelhamid Bakhta ([@AbdelStark](https://github.com/AbdelStark)), who kindly passed on the name. We're grateful to Abdelhamid for serving the Rust community before we published ours. The community-built SDK is now archived, but you can keep using it with `anthropic = "0.0.9"`.

> [!NOTE]
> **Public beta.** This SDK is pre-release software licensed under Apache 2.0. Use of the Claude API is governed by your agreement with Anthropic.
>
> As we continue development, there may be breaking changes that require updates to your code.
>
> **We'd love your feedback!** Please share any suggestions, bug reports, feature requests, or general thoughts by [filing an issue](https://github.com/anthropics/anthropic-sdk-rust/issues/new).

The Anthropic SDK for Rust provides access to the [Claude API](https://platform.claude.com/docs/en/api/overview) from Rust applications.

## Documentation

Full documentation is available at **[platform.claude.com/docs/en/api/sdks/rust](https://platform.claude.com/docs/en/api/sdks/rust)**.

The [reference](https://docs.rs/anthropic/latest/anthropic/) describes every type, method and Cargo feature.

## Installation

```sh
cargo add anthropic
```

## Getting started

```rust,no_run
use anthropic::{
    Client,
    types::messages::{MessageCreateParams, MessageParam, Model},
};

#[tokio::main]
async fn main() -> anthropic::Result<()> {
    let client = Client::from_env()?; // reads ANTHROPIC_API_KEY

    let params = MessageCreateParams::new(
        Model::ClaudeOpus5_6,
        [MessageParam::user("Hello, Claude")],
        1024,
    );
    let message = client.messages().create(params).await?;
    println!("{}", message.text());
    Ok(())
}
```

## Requirements

Rust 1.94.1+, a C compiler for the default TLS library, and a [tokio](https://tokio.rs) runtime for the default HTTP client.

## Contributing

This SDK is maintained by Anthropic.
See [CONTRIBUTING.md](./CONTRIBUTING.md).

## License

This project is licensed under the Apache License, Version 2.0. See the [LICENSE](LICENSE) file for details.
