# Security Policy

## Reporting a vulnerability

If you discover a security vulnerability in this project, please report it responsibly. Do not open a public GitHub issue.

Email: security@anthropic.com

You can also report through our [HackerOne submission form](https://hackerone.com/4f1f16ba-10d3-4d09-9ecc-c721aad90f24/embedded_submissions/new).

Include as much of the following as you can: a description of the vulnerability, steps to reproduce, potential impact, and a suggested fix if you have one.

## Response

We will acknowledge your report and work with you on a timeline for a fix and disclosure.

## Scope

This policy applies to the code in this repository. Vulnerabilities in third-party dependencies should be reported to the upstream maintainer, though we appreciate a heads-up if you believe the vulnerability affects this project.

## Supported versions

| Version | Supported |
| ------- | --------- |
| latest  | Yes       |

## Disclosure

We follow coordinated disclosure. After a fix is available, we will publish a security advisory on GitHub. We ask that reporters refrain from public disclosure until a fix has been released or 90 days have passed from the initial report, whichever comes first.

## Recognition

With your permission, we will acknowledge your contribution in the security advisory.
